# pyright-lsp

Python language server (Pyright) for Claude Code, providing static type checking and code intelligence.

## Supported Extensions
`.py`, `.pyi`

## Installation

Install Pyright globally via npm:

```bash
npm install -g pyright
```

Or with pip:

```bash
pip install pyright
```

Or with pipx (recommended for CLI tools):

```bash
pipx install pyright
```

## More Information
- [Pyright on npm](https://www.npmjs.com/package/pyright)
- [Pyright on PyPI](https://pypi.org/project/pyright/)
- [GitHub Repository](https://github.com/microsoft/pyright)
